# Claude Cookbooks

A collection of Jupyter notebooks and Python examples for building with the Claude API.

## Quick Start

```bash
# Install dependencies
uv sync --all-extras

# Install pre-commit hooks
uv run pre-commit install

# Set up API key
cp .env.example .env
# Edit .env and add your ANTHROPIC_API_KEY
```

## Development Commands

```bash
make format        # Format code with ruff
make lint          # Run linting
make check         # Run format-check + lint
make fix           # Auto-fix issues + format
make test          # Run pytest
```

Or directly with uv:

```bash
uv run ruff format .           # Format
uv run ruff check .            # Lint
uv run ruff check --fix .      # Auto-fix
uv run pre-commit run --all-files
```

## Code Style

- **Line length:** 100 characters
- **Quotes:** Double quotes
- **Formatter:** Ruff

Notebooks have relaxed rules for mid-file imports (E402), redefinitions (F811), and variable naming (N803, N806).

## Git Workflow

**Branch naming:** `<username>/<feature-description>`

**Commit format (conventional commits):**
```
feat(scope): add new feature
fix(scope): fix bug
docs(scope): update documentation
style: lint/format
```

## Key Rules

1. **API Keys:** Never commit `.env` files. Use `dotenv.load_dotenv()` then access keys via `os.environ` or `os.getenv()`

2. **Dependencies:** Use `uv add <package>` or `uv add --dev <package>`. Never edit pyproject.toml directly.

3. **Models:** Use current Claude models. Check platform.claude.com/docs for latest versions.
   - Opus: `claude-opus-5-5`
   - Sonnet: `claude-sonnet-5-5`
   - Fable: `claude-fable-5-1`
   - Haiku: `claude-haiku-5-5`
   - **Never use dated model IDs** (e.g., `claude-sonnet-4-5-20250929`). Always use the non-dated alias.
   - **Bedrock model IDs** follow a different format. Use the base Bedrock model ID from the docs:
     - Opus 5.5: `anthropic.claude-opus-5-5`
     - Sonnet 5.5: `anthropic.claude-sonnet-5-5`
     - Fable 5.1: `anthropic.claude-fable-5-1`
     - Haiku 5.5: `anthropic.claude-haiku-5-5`
     - Prepend `global.` for global endpoints (recommended): `global.anthropic.claude-opus-5-5`
     - Note: these are the IDs for Bedrock's Messages-API endpoint. Integrations that only go through InvokeModel (for example `boto3` `invoke_model`, or fine-tuning jobs) use the dated form instead, e.g. `anthropic.claude-haiku-4-5-20251001-v1:0`.

4. **Notebooks:**
   - Keep outputs in notebooks (intentional for demonstration)
   - One concept per notebook
   - Test that notebooks run top-to-bottom without errors

5. **Quality checks:** Run `make check` before committing. Pre-commit hooks validate formatting and notebook structure.

## Slash Commands

These commands are available in Claude Code and CI:

- `/notebook-review` - Review notebook quality
- `/model-check` - Validate Claude model references
- `/link-review` - Check links in changed files

## Project Structure

```
capabilities/      # Core Claude capabilities (RAG, classification, etc.)
evals/             # Model evaluation patterns and benchmarks
skills/            # Advanced skill-based notebooks
tool_use/          # Tool use and integration patterns
multimodal/        # Vision and image processing
misc/              # Batch processing, caching, utilities
third_party/       # Pinecone, Voyage, LlamaIndex integrations
extended_thinking/ # Extended reasoning patterns
scripts/           # Validation scripts
.claude/           # Claude Code commands and skills
```

## Adding a New Cookbook

1. Create notebook in the appropriate directory
2. Add entry to `registry.yaml` with title, description, path, authors, categories
3. Add author info to `authors.yaml` if new contributor
4. Run quality checks and submit PR
