# Contributing to Claude Cookbooks

Thank you for your interest in contributing to the Claude Cookbooks! This guide will help you get started with development and ensure your contributions meet our quality standards.

## Development Setup

### Prerequisites

- Python 3.11 or higher
- [uv](https://docs.astral.sh/uv/) package manager (recommended) or pip

### Quick Start

1. **Install uv** (recommended package manager):
   ```bash
   curl -LsSf https://astral.sh/uv/install.sh | sh
   ```
   
   Or with Homebrew:
   ```bash
   brew install uv
   ```

2. **Clone the repository**:
   ```bash
   git clone https://github.com/anthropics/claude-cookbooks.git
   cd claude-cookbooks
   ```

3. **Set up the development environment**:
   ```bash
   # Create virtual environment and install dependencies
   uv sync --all-extras
   
   # Or with pip:
   pip install -e ".[dev]"
   ```

4. **Install pre-commit hooks**:
   ```bash
   uv run pre-commit install
   # Or: pre-commit install
   ```

5. **Set up your API key**:
   ```bash
   cp .env.example .env
   # Edit .env and add your Claude API key
   ```

## Quality Standards

This repository uses automated tools to maintain code quality:

### The Notebook Validation Stack

- **[nbconvert](https://nbconvert.readthedocs.io/)**: Notebook execution for testing
- **[ruff](https://docs.astral.sh/ruff/)**: Fast Python linter and formatter with native Jupyter support
- **Claude AI Review**: Intelligent code review using Claude

**Note**: Notebook outputs are intentionally kept in this repository as they demonstrate expected results for users.

### Claude Code Slash Commands

This repository includes slash commands that work in both Claude Code (for local development) and GitHub Actions CI. These commands are automatically available when you work in this repository with Claude Code.

**Available Commands**:
- `/link-review` - Validate links in markdown and notebooks
- `/model-check` - Verify Claude model usage is current
- `/notebook-review` - Comprehensive notebook quality check

**Usage in Claude Code**:
```bash
# Run the same validations that CI will run
/notebook-review skills/my-notebook.ipynb
/model-check
/link-review README.md
```

These commands use the exact same validation logic as our CI pipeline, helping you catch issues before pushing. The command definitions are stored in `.claude/commands/` for both local and CI use.

### Before Committing

1. **Run quality checks**:
   ```bash
   uv run ruff check skills/ --fix
   uv run ruff format skills/
   
   uv run python scripts/validate_notebooks.py
   ```

2. **Test notebook execution** (optional, requires API key):
   ```bash
   uv run jupyter nbconvert --to notebook \
     --execute skills/classification/guide.ipynb \
     --ExecutePreprocessor.kernel_name=python3 \
     --output test_output.ipynb
   ```

### Pre-commit Hooks

Pre-commit hooks will automatically run before each commit to ensure code quality:

- Format code with ruff
- Validate notebook structure

If a hook fails, fix the issues and try committing again.

## Contribution Guidelines

### Notebook Best Practices

1. **Use environment variables for API keys**:
   ```python
   import os
   api_key = os.environ.get("ANTHROPIC_API_KEY")
   ```

2. **Use current Claude models**:
   - Use model aliases for better maintainability when available
   - Current models: `claude-opus-5-5`, `claude-sonnet-5-5`, `claude-fable-5-1`, `claude-haiku-5-5`
   - Never use dated model IDs; `claude-haiku-5-5` is a good low-cost default for examples
   - Check current models at: https://platform.claude.com/docs/en/about-claude/models/overview
   - Claude will automatically validate model usage in PR reviews

3. **Keep notebooks focused**:
   - One concept per notebook
   - Clear explanations and comments
   - Include expected outputs as markdown cells

4. **Test your notebooks**:
   - Ensure they run from top to bottom without errors
   - Use minimal tokens for example API calls
   - Include error handling

5. **Tag Managed Agents with the cookbook name**:
   ```python
   agent = client.beta.agents.create(
       name="cookbook-data-analyst",
       metadata={"anthropic_cookbook": "claude-cookbooks/data-analyst-agent"},
       ...
   )
   ```
   - Pass this on every `agents.create` call so we can see which cookbooks people run
   - The value is `claude-cookbooks/` plus the notebook filename in kebab-case (`data_analyst_agent.ipynb` becomes `data-analyst-agent`)
   - Use lowercase letters, digits, and hyphens only. A value in any other shape is ignored for attribution, with no error to warn you
   - Sessions inherit the tag from their agent, so `sessions.create` needs nothing

### Git Workflow

1. **Create a feature branch**:
   ```bash
   git checkout -b <your-name>/<feature-description>
   # Example: git checkout -b alice/add-rag-example
   ```

2. **Use conventional commits**:
   ```bash
   # Format: <type>(<scope>): <subject>
   
   # Types:
   feat     # New feature
   fix      # Bug fix
   docs     # Documentation
   style    # Formatting
   refactor # Code restructuring
   test     # Tests
   chore    # Maintenance
   ci       # CI/CD changes
   
   # Examples:
   git commit -m "feat(skills): add text-to-sql notebook"
   git commit -m "fix(api): use environment variable for API key"
   git commit -m "docs(readme): update installation instructions"
   ```

3. **Keep commits atomic**:
   - One logical change per commit
   - Write clear, descriptive messages
   - Reference issues when applicable

4. **Push and create PR**:
   ```bash
   git push -u origin your-branch-name
   gh pr create  # Or use GitHub web interface
   ```

### Pull Request Guidelines

1. **PR Title**: Use conventional commit format
2. **Description**: Include:
   - What changes you made
   - Why you made them
   - How to test them
   - Related issue numbers
3. **Keep PRs focused**: One feature/fix per PR
4. **Respond to feedback**: Address review comments promptly

## Testing

### Local Testing

Run the validation suite:

```bash
# Check all notebooks
uv run python scripts/validate_notebooks.py

# Run pre-commit on all files
uv run pre-commit run --all-files
```

### CI/CD

Our GitHub Actions workflows will automatically:

- Validate notebook structure
- Lint code with ruff
- Test notebook execution (for maintainers)
- Check links
- Claude reviews code and model usage

External contributors will have limited API testing to conserve resources.

## Getting Help

- **Issues**: [GitHub Issues](https://github.com/anthropics/claude-cookbooks/issues)
- **Discord**: [Anthropic Discord](https://www.anthropic.com/discord)

## Security

- Never commit API keys or secrets
- Use environment variables for sensitive data
- Report security issues privately to security@anthropic.com

## License

By contributing, you agree that your contributions will be licensed under the same license as the project (MIT License).