# Claude Cookbooks

The Claude Cookbooks provide code and guides designed to help developers build with Claude, offering copy-able code snippets that you can easily integrate into your own projects.

## Prerequisites

To make the most of the examples in this cookbook, you'll need a Claude API key (sign up for free [here](https://www.anthropic.com)).

While the code examples are primarily written in Python, the concepts can be adapted to any programming language that supports interaction with the Claude API.

If you're new to working with the Claude API, we recommend starting with our [Claude API Fundamentals course](https://github.com/anthropics/courses/tree/master/anthropic_api_fundamentals) to get a solid foundation.

## Explore Further

Looking for more resources to enhance your experience with Claude and AI assistants? Check out these helpful links:

- [Anthropic developer documentation](https://docs.claude.com/claude/docs/guide-to-anthropics-prompt-engineering-resources)
- [Anthropic support docs](https://support.anthropic.com)
- [Anthropic Discord community](https://www.anthropic.com/discord)

## Contributing

The Claude Cookbooks thrives on the contributions of the developer community. We value your input, whether it's submitting an idea, fixing a typo, adding a new guide, or improving an existing one. By contributing, you help make this resource even more valuable for everyone.

To avoid duplication of efforts, please review the existing issues and pull requests before contributing.

If you have ideas for new examples or guides, share them on the [issues page](https://github.com/anthropics/anthropic-cookbook/issues).

## Table of recipes

### Capabilities
- [Classification](https://github.com/anthropics/anthropic-cookbook/tree/main/capabilities/classification): Explore techniques for text and data classification using Claude.
- [Retrieval Augmented Generation](https://github.com/anthropics/anthropic-cookbook/tree/main/capabilities/retrieval_augmented_generation): Learn how to enhance Claude's responses with external knowledge.
- [Summarization](https://github.com/anthropics/anthropic-cookbook/tree/main/capabilities/summarization): Discover techniques for effective text summarization with Claude.

### Tool Use and Integration
- [Tool use](https://github.com/anthropics/anthropic-cookbook/tree/main/tool_use): Learn how to integrate Claude with external tools and functions to extend its capabilities.
  - [Customer service agent](https://github.com/anthropics/anthropic-cookbook/blob/main/tool_use/customer_service_agent.ipynb)
  - [Calculator integration](https://github.com/anthropics/anthropic-cookbook/blob/main/tool_use/calculator_tool.ipynb)
  - [SQL queries](https://github.com/anthropics/anthropic-cookbook/blob/main/misc/how_to_make_sql_queries.ipynb)

### Third-Party Integrations
- [Retrieval augmented generation](https://github.com/anthropics/anthropic-cookbook/tree/main/third_party): Supplement Claude's knowledge with external data sources.
  - [Vector databases (Pinecone)](https://github.com/anthropics/anthropic-cookbook/blob/main/third_party/Pinecone/rag_using_pinecone.ipynb)
  - [Web pages](https://github.com/anthropics/anthropic-cookbook/blob/main/misc/read_web_pages_with_haiku.ipynb)
- [Embeddings with Voyage AI](https://github.com/anthropics/anthropic-cookbook/blob/main/third_party/VoyageAI/how_to_create_embeddings.md)

### Multimodal Capabilities
- [Vision with Claude](https://github.com/anthropics/anthropic-cookbook/tree/main/multimodal): 
  - [Getting started with images](https://github.com/anthropics/anthropic-cookbook/blob/main/multimodal/getting_started_with_vision.ipynb)
  - [Best practices for vision](https://github.com/anthropics/anthropic-cookbook/blob/main/multimodal/best_practices_for_vision.ipynb)
  - [Interpreting charts and graphs](https://github.com/anthropics/anthropic-cookbook/blob/main/multimodal/reading_charts_graphs_powerpoints.ipynb)
  - [Extracting content from forms](https://github.com/anthropics/anthropic-cookbook/blob/main/multimodal/how_to_transcribe_text.ipynb)
- [Generate images with Claude](https://github.com/anthropics/anthropic-cookbook/blob/main/misc/illustrated_responses.ipynb): Use Claude with Stable Diffusion for image generation.

### Advanced Techniques
- [Sub-agents](https://github.com/anthropics/anthropic-cookbook/blob/main/multimodal/using_sub_agents.ipynb): Learn how to use Haiku as a sub-agent in combination with Opus.
- [Upload PDFs to Claude](https://github.com/anthropics/anthropic-cookbook/blob/main/misc/pdf_upload_summarization.ipynb): Parse and pass PDFs as text to Claude.
- [Automated evaluations](https://github.com/anthropics/anthropic-cookbook/blob/main/misc/building_evals.ipynb): Use Claude to automate the prompt evaluation process.
- [Enable JSON mode](https://github.com/anthropics/anthropic-cookbook/blob/main/misc/how_to_enable_json_mode.ipynb): Ensure consistent JSON output from Claude.
- [Create a moderation filter](https://github.com/anthropics/anthropic-cookbook/blob/main/misc/building_moderation_filter.ipynb): Use Claude to create a content moderation filter for your application.
- [Prompt caching](https://github.com/anthropics/anthropic-cookbook/blob/main/misc/prompt_caching.ipynb): Learn techniques for efficient prompt caching with Claude.
- [Cost optimization](https://github.com/anthropics/anthropic-cookbook/blob/main/cost_optimization/cost_optimization.ipynb): Work through a cost optimization checklist on an agent, measuring pass rate and cost per task to find the Pareto-optimal configuration.
- [Latency optimization](https://github.com/anthropics/anthropic-cookbook/blob/main/latency_optimization/latency_optimization.ipynb): Work through the latency levers on an agent, measuring time to first token, task time, and accuracy to pick the fastest configuration that clears your quality bar.

## Additional Resources

- [Anthropic on AWS](https://github.com/aws-samples/anthropic-on-aws): Explore examples and solutions for using Claude on AWS infrastructure.
- [AWS Samples](https://github.com/aws-samples/): A collection of code samples from AWS which can be adapted for use with Claude. Note that some samples may require modification to work optimally with Claude.
